Thank you for everything you ship. 6 months of Claude Max on us.

Open-source contributors keep the ecosystem running. The Claude for Open Source Program is our way of saying thank you for all your hard work, with 6 months of free Claude Max 20x. Apply now.

Who should apply:

  • Maintainers and library authors: You maintain packages that others build on: 500 or more dependent repos, 100 or more dependent packages, or 200,000 or more combined monthly downloads across any registry (npm, PyPI, crates.io, RubyGems, or similar)
  • Core contributors: You're a listed committer or maintainer on a recognized foundation or language project: CPython, Rust team, Node.js TSC, Apache PMC, CNCF, Kubernetes, Linux kernel, Django, Rails, or similar
  • Active contributors: You've authored 100 or more pull requests merged into repos you don't own in the last 12 months
  • Community builders: One of your repos has had 20 or more unique external contributors with merged pull requests in the last 12 months
  • Critical infrastructure: Any repo you maintain has an OpenSSF criticality score of 0.4 or above

Don't quite fit? If you maintain something the ecosystem quietly depends on, apply anyway and tell us about it.

How it works

At the end of the 6-month period, your complimentary subscription ends. We'll email you before it does. If you had a paid plan, it resumes at your prior plan and rate unless you cancel; otherwise your account returns to the free plan.

Read Terms and Conditions.