Contact Anthropic’s Education team
Connect with us to learn more about how Anthropic partners with academic institutions
For students:
- Apply to be a Claude Campus Ambassador
- Sign up to be a Student Builder
Connect with us to learn more about how Anthropic partners with academic institutions
For students: