Skip to main content
Product
Products
Claude
Claude Code
Claude Cowork
Claude Duet
Claude Platform
Claude Tag
Specialized
Claude Security
Claude Science
Capabilities
Artifacts
Plugins
Skills
Extensions
Claude in Chrome
Claude for Google Workspace
Claude for Microsoft 365
Models
Mythos (including Fable)
Opus
Sonnet
Haiku
Developers
Build with
Claude Code
Claude Platform
Claude Ship
Code Review
Managed Agents
For developers
Changelog
Claude Academy
Community
Cookbooks
Developer blog
Platform Docs
Enterprise
Enterprise
Overview
Claude Code for Enterprise
Claude Platform
Claude Ship
Use Cases
AI Agents
Coding
Commerce
Departments
Customer support
Cybersecurity
Legal
Sales
Industries
Financial advisors
Financial services
Government
Healthcare
Higher education
K-12 teachers
Life sciences
Manufacturing
Nonprofits
More for enterprises
Claude Partner Network
Startup program
Resources
Insights
Resources
Articles
Webinars
Changelog
Customer stories
Marketplace
Anthropic news
Learn
Claude Academy
Courses
Tutorials
Use cases
Connect
Events
Community
Pricing
Overview
API
Login
Contact sales
Try Claude
Contact sales
/
Life sciences
Explore here
Ask questions about this page
Copy as markdown
Contact sales
Add your details and we’ll reach out to you soon.