Skip to main content
Product
Products
Claude
Claude Code
Claude Cowork
Claude Duet
Claude Platform
Claude Tag
Specialized
Claude Security
Claude Science
Capabilities
Artifacts
Plugins
Skills
Extensions
Claude in Chrome
Claude for Google Workspace
Claude for Microsoft 365
Models
Mythos (including Fable)
Opus
Sonnet
Haiku
Developers
Build with
Claude Code
Claude Platform
Claude Ship
Code Review
Managed Agents
For developers
Changelog
Claude Academy
Community
Cookbooks
Developer blog
Platform Docs
Enterprise
Enterprise
Overview
Claude Code for Enterprise
Claude Platform
Claude Ship
Use Cases
AI Agents
Coding
Commerce
Departments
Customer support
Cybersecurity
Legal
Sales
Industries
Financial advisors
Financial services
Government
Healthcare
Higher education
K-12 teachers
Life sciences
Manufacturing
Nonprofits
More for enterprises
Claude Partner Network
Startup program
Resources
Insights
Resources
Articles
Webinars
Changelog
Customer stories
Marketplace
Anthropic news
Learn
Claude Academy
Courses
Tutorials
Use cases
Connect
Events
Community
Pricing
Overview
API
Login
Contact sales
Try Claude
Contact sales
/
Nonprofits
Explore here
Ask questions about this page
Copy as markdown
Contact sales
Submit the details about your nonprofit below and we’ll reach out to you soon.