Eligibility is determined at Anthropic’s sole discretion. We consider multiple factors when evaluating VC partners, including but not limited to fund performance and market traction, maturity and scope of the fund’s AI investment strategy, and existing Claude adoption and integration among portfolio companies. Anthropic reserves the right to modify these criteria or reject any application without providing specific reasons for such determination.
Note:
Apply to the Anthropic VC partner program
We partner with venture capital firms that back fast-growing, AI-native startups. If your fund is actively investing in founders building on AI — and you want to connect your portfolio companies with Claude — we’d love to hear from you. Apply below to join the Anthropic VC Partner Program.
Who should apply: Venture capital firms that invest in AI-native startups across stages, with portfolio companies already building on or eager to adopt Claude.